# Claude.ai MCP Integration

This repository is the communication hub for **MCP (Model Context Protocol) integration in Claude.ai**. Use it to stay updated on technical changes and to report bugs or request features.

## How to Stay Updated

**For announcements only** (low noise):
1. Go to [Discussions](../../discussions)
2. Select the Announcements category, go to any message in the list, then click **Subscribe**

You'll be notified of:
- Protocol changes (SSE deprecation, Streamable HTTP updates)
- Session behavior changes
- New MCP capabilities
- Breaking changes and deprecations
- Security updates

## Report a Bug or Request a Feature

Use [Issues](../../issues/new/choose) to:
- Report bugs with MCP servers or integrations
- Request new features or improvements

## What This Covers

- **Integrations** - Connecting MCP servers to Claude.ai
- **Session Management** - Initialization, reconnection, and lifecycle behavior
- **Protocol Support** - SSE, Streamable HTTP, transport changes
- **Tool & Resource Handling** - How Claude.ai discovers and invokes MCP tools
- **OAuth & Authentication** - Token handling for MCP servers

## What This Does NOT Cover

- The MCP specification itself → [modelcontextprotocol/specification](https://github.com/modelcontextprotocol/specification)
- MCP SDKs → [modelcontextprotocol](https://github.com/modelcontextprotocol)
- General Claude.ai issues (non-MCP) → [support.anthropic.com](https://support.anthropic.com)

## Resources

- [MCP Specification](https://spec.modelcontextprotocol.io)
- [MCP Directory](https://www.claudemcp.com)

## License

Use is subject to [Anthropic's Commercial Terms of Service](https://www.anthropic.com/legal/commercial-terms).
