# Security Policy

## Reporting Security Issues

If you discover a security vulnerability related to Claude.ai or MCP integration, please report it through Anthropic's responsible disclosure program:

**https://www.anthropic.com/responsible-disclosure**

Please do not report security vulnerabilities through public GitHub issues.

## Scope

This repository is for announcements and community feedback about MCP integration in Claude.ai. Security issues that should be reported include:

- Vulnerabilities in Claude.ai's MCP Connector
- Authentication/authorization bypass in MCP integrations
- Data exposure through MCP tools or resources

## Out of Scope

- Issues with the MCP protocol specification (report to [modelcontextprotocol/specification](https://github.com/modelcontextprotocol/specification))
- Issues with third-party MCP servers (report to the server maintainer)
- General Claude.ai security issues unrelated to MCP
